# Agent Skills Overview
Source: https://agentskills.io/home

A standardized way to give AI agents new capabilities and expertise.

## What are Agent Skills?

Agent Skills are a lightweight, open format for extending AI agent capabilities with specialized knowledge and workflows.

At its core, a skill is a folder containing a `SKILL.md` file. This file includes metadata (`name` and `description`, at minimum) and instructions that tell an agent how to perform a specific task. Skills can also bundle scripts, reference materials, templates, and other resources.

```
my-skill/
├── SKILL.md          # Required: metadata + instructions
├── scripts/          # Optional: executable code
├── references/       # Optional: documentation
├── assets/           # Optional: templates, resources
└── ...               # Any additional files or directories
```

## Why Agent Skills?

Agents are increasingly capable, but often don't have the context they need to do real work reliably. Skills solve this by packaging procedural knowledge and company-, team-, and user-specific context into portable, version-controlled folders that agents load on demand. This gives agents:

* **Domain expertise**: Capture specialized knowledge — from legal review processes to data analysis pipelines to presentation formatting — as reusable instructions and resources.
* **Repeatable workflows**: Turn multi-step tasks into consistent, auditable procedures.
* **Cross-product reuse**: Build a skill once and use it across any skills-compatible agent.

## How do Agent Skills work?

Agents load skills through **progressive disclosure**, in three stages:

1. **Discovery**: At startup, agents load only the name and description of each available skill, just enough to know when it might be relevant.

2. **Activation**: When a task matches a skill's description, the agent reads the full `SKILL.md` instructions into context.

3. **Execution**: The agent follows the instructions, optionally executing bundled code or loading referenced files as needed.

Full instructions load only when a task calls for them, so agents can keep many skills on hand with only a small context footprint.

## Where can I use Agent Skills?

Agent Skills are supported by a large number of AI tools and agentic clients — see the [Client Showcase](/clients) to explore some of them!

## Open development

The Agent Skills format was originally developed by [Anthropic](https://www.anthropic.com/), released as an open standard, and has been adopted by a growing number of agent products. The standard is open to contributions from the broader ecosystem.

Come join the discussion on [GitHub](https://github.com/agentskills/agentskills) or [Discord](https://discord.gg/MKPE9g8aUy)!

## Get started with Agent Skills

> [card] [Quickstart](/skill-creation/quickstart)
>
> Create your first Agent Skill and see it in action.

> [card] [Specification](/specification)
>
> The complete format specification for Agent Skills.