# Specification
Source: https://agentskills.io/specification

The complete format specification for Agent Skills.

## Directory structure

A skill is a directory containing, at minimum, a `SKILL.md` file:

```
skill-name/
├── SKILL.md          # Required: metadata + instructions
├── scripts/          # Optional: executable code
├── references/       # Optional: documentation
├── assets/           # Optional: templates, resources
└── ...               # Any additional files or directories
```

## `SKILL.md` format

The `SKILL.md` file must contain YAML frontmatter followed by Markdown content.

### Frontmatter

| Field | Required | Constraints |
| - | - | - |
| `name` | Yes | Max 64 characters. Lowercase letters, numbers, and hyphens only. Must not start or end with a hyphen. |
| `description` | Yes | Max 1024 characters. Non-empty. Describes what the skill does and when to use it. |
| `license` | No | License name or reference to a bundled license file. |
| `compatibility` | No | Max 500 characters. Indicates environment requirements (intended product, system packages, network access, etc.). |
| `metadata` | No | Arbitrary key-value mapping for additional metadata (a map from string keys to string values). |
| `allowed-tools` | No | Space-separated string of pre-approved tools the skill may use. (Experimental) |

> [card]
>
> **Minimal example:**
>
> ```markdown SKILL.md theme={null}
> ---
> name: skill-name
> description: A description of what this skill does and when to use it.
> ---
> ```
>
> **Example with optional fields:**
>
> ```markdown SKILL.md theme={null}
> ---
> name: pdf-processing
> description: Extract PDF text, fill forms, merge files. Use when handling PDFs.
> license: Apache-2.0
> metadata:
>   author: example-org
>   version: "1.0"
> ---
> ```

#### `name` field

The required `name` field:

* Must be 1-64 characters
* May only contain unicode lowercase alphanumeric characters (`a-z`, `0-9`) and hyphens (`-`)
* Must not start or end with a hyphen (`-`)
* Must not contain consecutive hyphens (`--`)
* Must match the parent directory name

> [card]
>
> **Valid examples:**
>
> ```yaml theme={null}
> name: pdf-processing
> ```
>
> ```yaml theme={null}
> name: data-analysis
> ```
>
> ```yaml theme={null}
> name: code-review
> ```
>
> **Invalid examples:**
>
> ```yaml theme={null}
> name: PDF-Processing  # uppercase not allowed
> ```
>
> ```yaml theme={null}
> name: -pdf  # cannot start with hyphen
> ```
>
> ```yaml theme={null}
> name: pdf--processing  # consecutive hyphens not allowed
> ```

#### `description` field

The required `description` field:

* Must be 1-1024 characters
* Should describe both what the skill does and when to use it
* Should include specific keywords that help agents identify relevant tasks

> [card]
>
> **Good example:**
>
> ```yaml theme={null}
> description: Extracts text and tables from PDF files, fills PDF forms, and merges multiple PDFs. Use when working with PDF documents or when the user mentions PDFs, forms, or document extraction.
> ```
>
> **Poor example:**
>
> ```yaml theme={null}
> description: Helps with PDFs.
> ```

#### `license` field

The optional `license` field:

* Specifies the license applied to the skill
* We recommend keeping it short (either the name of a license or the name of a bundled license file)

> [card]
>
> **Example:**
>
> ```yaml theme={null}
> license: Proprietary. LICENSE.txt has complete terms
> ```

#### `compatibility` field

The optional `compatibility` field:

* Must be 1-500 characters if provided
* Should only be included if your skill has specific environment requirements
* Can indicate intended product, required system packages, network access needs, etc.

> [card]
>
> **Examples:**
>
> ```yaml theme={null}
> compatibility: Designed for Claude Code (or similar products)
> ```
>
> ```yaml theme={null}
> compatibility: Requires git, docker, jq, and access to the internet
> ```
>
> ```yaml theme={null}
> compatibility: Requires Python 3.14+ and uv
> ```

> [!NOTE]
>
> Most skills do not need the `compatibility` field.

#### `metadata` field

The optional `metadata` field:

* A map from string keys to string values
* Clients can use this to store additional properties not defined by the Agent Skills spec
* We recommend making your key names reasonably unique to avoid accidental conflicts

> [card]
>
> **Example:**
>
> ```yaml theme={null}
> metadata:
>   author: example-org
>   version: "1.0"
> ```

#### `allowed-tools` field

The optional `allowed-tools` field:

* A space-separated string of tools that are pre-approved to run
* Experimental. Support for this field may vary between agent implementations

> [card]
>
> **Example:**
>
> ```yaml theme={null}
> allowed-tools: Bash(git:*) Bash(jq:*) Read
> ```

### Body content

The Markdown body after the frontmatter contains the skill instructions. There are no format restrictions. Write whatever helps agents perform the task effectively.

Recommended sections:

* Step-by-step instructions
* Examples of inputs and outputs
* Common edge cases

Note that the agent will load this entire file once it's decided to activate a skill. Consider splitting longer `SKILL.md` content into referenced files.

## Optional directories

A skill directory may contain any files and directories beyond the required `SKILL.md`. The conventions below are recommendations for organizing common types of content.

### `scripts/`

Contains executable code that agents can run. Scripts should:

* Be self-contained or clearly document dependencies
* Include helpful error messages
* Handle edge cases gracefully

Supported languages depend on the agent implementation. Common options include Python, Bash, and JavaScript.

### `references/`

Contains additional documentation that agents can read when needed:

* `REFERENCE.md` - Detailed technical reference
* `FORMS.md` - Form templates or structured data formats
* Domain-specific files (`finance.md`, `legal.md`, etc.)

Keep individual [reference files](#file-references) focused. Agents load these on demand, so smaller files mean less use of context.

### `assets/`

Contains static resources:

* Templates (document templates, configuration templates)
* Images (diagrams, examples)
* Data files (lookup tables, schemas)

## Progressive disclosure

Agents load skills *progressively*, pulling in more detail only as a task calls for it. Skills should be structured to take advantage of this:

1. **Metadata** (\~100 tokens): The `name` and `description` fields are loaded at startup for all skills
2. **Instructions** (\< 5000 tokens recommended): The full `SKILL.md` body is loaded when the skill is activated
3. **Resources** (as needed): Files (e.g. those in `scripts/`, `references/`, or `assets/`) are loaded only when required

Keep your main `SKILL.md` under 500 lines. Move detailed reference material to separate files.

## File references

When referencing other files in your skill, use relative paths from the skill root:

```markdown SKILL.md theme={null}
See [the reference guide](references/REFERENCE.md) for details.

Run the extraction script:
scripts/extract.py
```

Keep file references one level deep from `SKILL.md`. Avoid deeply nested reference chains.

## Validation

Use the [skills-ref](https://github.com/agentskills/agentskills/tree/main/skills-ref) reference library to validate your skills:

```bash theme={null}
skills-ref validate ./my-skill
```

This checks that your `SKILL.md` frontmatter is valid and follows all naming conventions.